How Curative is building a national provider network with agents on Claude

Curative’s deal-making agent negotiates 2,000+ provider contracts a week.

Read more
Article
Oct 5, 2026

How Cresta turned CX expertise into an agent builder on the Claude Agent SDK

See how Cresta built Conductor, an agent that builds other agents, on the Claude Agent SDK, and how the team evaluates it with every new Claude model.

Claude Platform
Article
Aug 26, 2026

How Warp builds self-improving agents on Claude

Learn how Warp devised a simple development pattern that anyone can use to create self-improving agents.

Claude Platform
Article
Jul 22, 2026

How Outtake built a cyber investigator on Claude

How Outtake ensures multi-hour agent sessions stay on track to uncover attack network operations

Claude CodeClaude Platform
Article
May 27, 2026

How CodeRabbit used Claude to build an agent orchestration system

CodeRabbit built a layer on Claude that sits between a coding request and a coding agent, producing a structured coding plan the team can review before any code gets generated.

Claude Code
Article
Apr 30, 2026

How Kepler built verifiable AI for financial services with Claude

Inside a platform that indexes 26M+ SEC filings, earnings call transcripts, IR presentations, consensus estimates, and private data across 14,000+ companies and 27 global markets, and how the team behind it built AI that validates every number to the exact filing, page, and line item.

Claude Platform
Article
Apr 8, 2026

How Carta Healthcare gets AI to reason like a clinical abstractor

Inside a clinical data abstraction platform processing 22,000 surgical cases a year—and how the team reached 99% accuracy by getting context engineering right. ‍

Claude Platform