Products
  • Claude
  • Claude Code
  • Claude Cowork
  • Claude Duet
  • Claude Platform
  • Claude Tag
Specialized
  • Claude Security
  • Claude Science
Capabilities
  • Artifacts
  • Design
  • Connectors
  • Plugins
  • Skills
Extensions
  • Claude in Chrome
  • Claude for Google Workspace
  • Claude for Microsoft 365
Models
  • Mythos (including Fable)
  • Opus
  • Sonnet
  • Haiku
Import to Claude
Download apps
Login (opens in new tab)
Build with
  • Claude Code
  • Claude Platform
  • Claude Ship
  • Code Review
  • Managed Agents
For developers
  • Changelog
  • Claude Academy
  • Community
  • Cookbooks
  • Developer blog
  • Platform Docs
Developer docs
Console
Enterprise
  • Overview
  • Claude Code for Enterprise
  • Claude Platform
  • Claude Ship
Use Cases
  • AI Agents
  • Coding
  • Commerce
Departments
  • Customer support
  • Cybersecurity
  • Legal
  • Sales
Industries
  • Financial advisors
  • Financial services
  • Government
  • Healthcare
  • Higher education
  • K-12 teachers
  • Life sciences
  • Manufacturing
  • Nonprofits
Browse marketplace
Customers
Contact sales
Insights
  • Resources
  • Articles
  • Webinars
  • Customer stories
  • Marketplace
  • Anthropic news
Learn
  • Claude Academy
  • Courses
  • Tutorials
  • Use cases
Connect
  • Events
  • Community
  • Overview
  • API
Login
Contact salesTry Claude

Claude Resources

HomeArticlesGuidesWebinarsVideos
HomeArticlesGuidesWebinarsVideos

Notes from the Field

In our Notes from the Field series, Anthropic's forward deployed engineers share best practices from real customer deployments. Each post turns what they've learned getting Claude into production into steps your own team can follow.

01 Start here

How Anthropic's engineers turn ideas into AI agents

The process our forward deployed engineers use to get agents through use case intake, design, evals, and sign-off, and into production in large enterprises.

Read more
Article
Nov 13, 2026

Building always-on agents

Always-on agents run indefinitely, deciding how and when to act across many sessions. This guide walks through their core primitives and how they fit together.

Claude Platform
Article
Oct 22, 2026

Building agents: When to fold subagents into your main agent loop

When building agents in Claude Platform, using fewer subagents in favor of progressively disclosed context and tools can improve quality while reducing cost and latency. Here’s when and how to migrate.

Claude Platform
Article
Sep 23, 2026

How to prepare for AI-driven code modernization projects

How to organize AI-driven modernization projects for critical systems and regulated enterprises.

Claude Code

© 2026 Anthropic PBC

Products

  • Claude
  • Claude Code
  • Claude Cowork
  • Claude Duet
  • Claude Tag
  • Claude Science
  • Claude Security
  • Claude Ship
  • Code Review
  • Download app
  • Pricing
  • Log in

Capabilities

  • Artifacts
  • Design
  • Connectors
  • Plugins
  • Skills

Extensions

  • Claude in Chrome
  • Claude for Google Workspace
  • Claude for Microsoft 365

Models

  • Mythos (including Fable)
  • Opus
  • Sonnet
  • Haiku

Enterprise

  • Overview
  • Claude Code for Enterprise

Departments

  • Customer support
  • Cybersecurity
  • Legal
  • Sales

Industries

  • Financial advisors
  • Financial services
  • Government
  • Healthcare
  • Higher education
  • K-12 teachers
  • Life sciences
  • Manufacturing
  • Nonprofits
  • Small business

Programs

  • Campus
  • Frontier Academy
  • Scientists
  • Startups

Developers

  • Developer docs
  • Developer blog
  • Community
  • Console
  • Engineering at Anthropic

Platform

  • Overview
  • Marketplace
  • Claude on AWS
  • Google Cloud
  • Microsoft Foundry
  • Managed Agents

Resources

  • Overview
  • Articles
  • Webinars
  • Claude partner network
  • Claude Academy
  • Customer stories
  • Events
  • Powered by Claude
  • Service partners

Help and security

  • Availability
  • Check files
  • Regional compliance
  • Report abuse
  • Security and compliance
  • Status
  • Support center

Company

  • Anthropic
  • Careers
  • Policy
  • Research
  • Anthropic news
  • Policy on the AI Exponential
  • Responsible Scaling Policy
  • Transparency

Terms and policies

  • Privacy policy
  • Responsible disclosure policy
  • Terms of service: Commercial
  • Terms of service: Consumer
  • Terms of Service: US K-12
  • Data Processing Agreement: US K-12
  • Usage Policy

Products

  • Claude
  • Claude Code
  • Claude Cowork
  • Claude Duet
  • Claude Tag
  • Claude Science
  • Claude Security
  • Claude Ship
  • Code Review
  • Download app
  • Pricing
  • Log in

Capabilities

  • Artifacts
  • Design
  • Connectors
  • Plugins
  • Skills

Extensions

  • Claude in Chrome
  • Claude for Google Workspace
  • Claude for Microsoft 365

Models

  • Mythos (including Fable)
  • Opus
  • Sonnet
  • Haiku

Enterprise

  • Overview
  • Claude Code for Enterprise

Departments

  • Customer support
  • Cybersecurity
  • Legal
  • Sales

Industries

  • Financial advisors
  • Financial services
  • Government
  • Healthcare
  • Higher education
  • K-12 teachers
  • Life sciences
  • Manufacturing
  • Nonprofits
  • Small business

Programs

  • Campus
  • Frontier Academy
  • Scientists
  • Startups

Developers

  • Developer docs
  • Developer blog
  • Community
  • Console
  • Engineering at Anthropic

Platform

  • Overview
  • Marketplace
  • Claude on AWS
  • Google Cloud
  • Microsoft Foundry
  • Managed Agents

Resources

  • Overview
  • Articles
  • Webinars
  • Claude partner network
  • Claude Academy
  • Customer stories
  • Events
  • Powered by Claude
  • Service partners

Help and security

  • Availability
  • Check files
  • Regional compliance
  • Report abuse
  • Security and compliance
  • Status
  • Support center

Company

  • Anthropic
  • Careers
  • Policy
  • Research
  • Anthropic news
  • Policy on the AI Exponential
  • Responsible Scaling Policy
  • Transparency

Terms and policies

  • Privacy policy
  • Responsible disclosure policy
  • Terms of service: Commercial
  • Terms of service: Consumer
  • Terms of Service: US K-12
  • Data Processing Agreement: US K-12
  • Usage Policy

© 2026 Anthropic PBC


Add to Preferred Sources