Building agents: When to fold subagents into your main agent loop

When building agents in Claude Platform, using fewer subagents in favor of progressively disclosed context and tools can improve quality while reducing cost and latency. Here’s when and how to migrate.

Read more
Article
Apr 30, 2026

Building AI agents for the enterprise

In this guide, we share how leading organizations are using agents to transform their work today, and how Claude Cowork brings these capabilities to every team.

Claude Cowork
Article
Jun 10, 2026

The evolution of agentic surfaces: building with Claude Managed Agents

As model intelligence and agentic harnesses evolve, Anthropic's Claude Managed Agents allows teams to build and deploy agents in production environments reliably at scale. Here’s why and how teams are using it.

Claude Platform
Article
Apr 10, 2026

Multi-agent coordination patterns: Five approaches and when to use them

Five multi-agent coordination patterns, their trade-offs, and when to evolve from one to another.

Claude Platform
Article
Apr 22, 2026

Building agents that reach production systems with MCP

Claude Platform
Webinar
On demand

How to ship and scale agents with Claude Managed Agents

Build and ship a working incident-investigator agent on Anthropic's Managed Agents platform: define an Agent, Environment, and…

Claude Managed Agents
(opens in new tab)
Article
Nov 13, 2026

Building always-on agents

Always-on agents run indefinitely, deciding how and when to act across many sessions. This guide walks through their core primitives and how they fit together.

Claude Platform
Article
Dec 7, 2026

How Anthropic's engineers turn ideas into AI agents

The process our forward deployed engineers use to get agents through use case intake, design, evals, and sign-off, and into production in large enterprises.

Claude Platform
Article
Apr 2, 2026

Agent Harness Design: 3 Patterns for Harnessing Claude's Intelligence

Building applications that balance intelligence, latency, and cost.

Claude Platform
Article
Jan 23, 2026

Building multi-agent systems: When and how to use them

While single-agent systems handle most enterprise workflows effectively, multi-agent architectures can unlock additional value for your organization. Learn when and how to use them.

Claude Platform 1 more: Claude Code
Article
Dec 14, 2026

Don't let infrastructure slow down your agent build

Enterprise agent projects are rarely delayed because the agent is too hard to build. More often, they are blocked on data, access, and infrastructure.

Claude Platform
Claude Academy

Keep learning