How the Claude Code team does code review

How do you review code at the volume agents produce it? The Claude Code team shares its review process, from Claude verifying its own work to risk-tiered human approval, plus a checklist for adopting it.

Read more (opens in new tab)
Article
Dec 17, 2026

The path to an AI-native SDLC: where and how to start

The prerequisites and three steps for getting started: agree on targets, find your biggest bottleneck, and fix it with one team.

Claude Code
Article
Dec 16, 2026

How the Claude Code team uses Artifacts

Some artifacts serve a purpose for a short period of time, others become lasting tools a team comes back to. This is how the Claude Code team tells them apart and keeps the lasting ones up to date.

Article
Dec 16, 2026

Rethinking Claude Code best practices

Our best practices moved from the prompt to your setup. Here’s how to set up long-running sessions that are more secure, stay on task, and end up with code that passes your checks.

Claude Code
(opens in new tab)
Article
May 14, 2026

How Claude Code works in large codebases: Best practices and where to start

The most successful Claude Code deployments share a set of recognizable patterns across configurations, tooling, and org structure. This article is part of Claude Code at scale, a new series covering best practices for engineering organizations building with Claude Code at enterprise scale.

Claude Code
Article
Jun 18, 2026

Steering Claude Code: when to use CLAUDE.md, skills, hooks, and subagents

Claude Code
Article
Jun 3, 2026

Running an AI-native engineering org

At Code w/ Claude SF 2026, Director of Engineering for Claude Code and Claude Cowork Fiona Fung walked through how the team’s processes and structure changed once agentic coding became the default way of working.

Claude Code
Webinar
On demand

Claude Code: Foundations

New to Claude Code? You’re in the right place. Join Anthropic's Claude Code specialist team for a hands-on introduction to…

Claude Code
(opens in new tab)
Article
Jul 16, 2026

How Anthropic runs large-scale code migrations with Claude Code

A step-by-step guide to running large code migrations with AI agents — including Bun's million-line Zig-to-Rust port.

Claude Code
Article
Aug 21, 2026

The AI-native SDLC playbook

How to transform your software development lifecycle with AI—stage by stage. ‍

Claude Enterprise 2 more: Claude Code and Claude Tag
Article
Jul 24, 2025

How Anthropic teams use Claude Code

Teams across Anthropic use Claude Code for everything from debugging production issues and navigating unfamiliar codebases to building custom automation tools. Here's how.

Claude Code
Article
Dec 8, 2026

Our PRs doubled every 45 days. Here's how code review kept up.

How we decide which changes need a human reviewer: across the Claude Code CLI and the Claude apps, reverts fell by about two thirds while we landed more than seven times as many changes.

Claude Code
(opens in new tab)
Article
Dec 3, 2026

Understanding the business value of Claude Code

We share findings from the IDC study, sponsored by Anthropic, of how four enterprises use Claude Code across the software development life cycle and the value they have realized.

Claude Code
Article
Jun 30, 2026

Loop engineering: Getting started with loops

Learn how the Claude Code team defines agentic loops, with practical guidance on progressing from turn-based to goal-based, time-based, and proactive loops—and when to use each.

Claude Code