Maximizing the value of your Claude Code sessions

How to run efficient sessions that get the most value from every token.

Read more
Article
Dec 17, 2026

How to evaluate new models: four best practices from six teams

Optiver, Rogo, Deloitte, Walleye Capital, Factory, and Box on building evals from real work and finding the right balance between quality and cost.

Article
Aug 4, 2026

A guide to cost visibility and control in Claude

Learn how to optimize costs on Claude Enterprise with cost controls for IT admins.

Claude Enterprise
Article
Sep 8, 2026

Reducing cost and improving performance with Claude Platform

Tuning prompt caching, instructions, and effort can reduce Claude's cost without sacrificing application performance.

Claude Platform
Article
Jul 24, 2026

Claude models explained: choosing the best model for your use case

Claude Code 4 more: Claude Cowork, Claude Design, Claude Enterprise, and Claude Platform
Webinar
Upcoming | Multiple dates

Controlling Cost and Maximizing Value: Guidance for Enterprise Admins

Join Anthropic for a practical session on Claude Enterprise cost controls and value realization. In 45 minutes we'll walk…

Claude Enterprise
Article
Jul 7, 2026

Choosing a Claude model and effort level in Claude Code

Claude Code
Article
Apr 9, 2026

The advisor strategy: Give agents an intelligence boost

Pair Opus as an advisor with Sonnet or Haiku as an executor, and get near Opus-level intelligence in your agents at a fraction of the cost.

Claude Platform
Article
Oct 27, 2026

Manage costs and demonstrate ROI for Claude Code on Google Cloud

Best practices for managing costs and measuring return on investment for Claude Code on Google Cloud.

Claude Code
Article
Jul 2, 2026

Giving admins more visibility and control over Claude spend

New analytics and cost controls are available for Claude Enterprise.

Claude Enterprise
Article
Dec 14, 2026

Introducing a model router for Claude Enterprise

Claude Enterprise 1 more: Claude apps