Updating our coordinated vulnerability disclosure policy timelines

We’re shortening our vulnerability disclosure window from 90 days to 30 days for high- and critical-severity issues, and to 45 days for all other issues.

Read more (opens in new tab)
Article
Oct 27, 2026

Discovering and exploiting vulnerabilities in critical, real-world software with Claude

Over the past few months, we’ve used an unreleased, internal research model to find critical vulnerabilities in some of the world’s most widely used software, such as browsers and operating systems. In this post, we share details of five attack chains, which led to remote code execution and other critical impacts with little to no user interaction.

(opens in new tab)
Article
Oct 22, 2026

LLMs are making formal software verification feasible at a much larger scale

We need ways to prove that code is free of bugs. Formal software verification could provide this guarantee.

(opens in new tab)
Article
Oct 20, 2026

Using Claude to reduce the attack surface of code

Automated attack surface analysis and reduction can meaningfully improve the security of deployed software in the near term. In this post, we preview data we’ve collected from applying attack surface reduction techniques to large open-source codebases using Claude.

(opens in new tab)
Article
Oct 8, 2026

Launching an opt-in vulnerability-finding service for open-source software

We’re launching OSS Scanner, an opt-in vulnerability scanner for the open-source ecosystem informed by our experience using Claude to find vulnerabilities during Project Glasswing. Projects that join will receive thorough, periodic security scans by our strongest models at no cost.

(opens in new tab)
Article
Sep 29, 2026

GLM-5.3 and the spread of advanced cyber capabilities

GLM-5.3 can autonomously build end-to-end cyber exploits, but unlike other frontier models, it was released without meaningful safeguards to limit misuse.

(opens in new tab)
Article
Sep 10, 2026

Countering misuse of AI: September 2026

Case studies from threat actors disrupted between December 2025 and August 2026 across seven areas of harm, from cyber operations to biological misuse.

(opens in new tab)
Article
Jul 28, 2026

Discovering cryptographic weaknesses with Claude

Anthropic researchers find weaknesses in cryptographic algorithms with Claude Mythos Preview.

(opens in new tab)
Article
Jun 8, 2026

Measuring LLMs’ impact on N-day exploits

N-days are disclosed but unpatched vulnerabilities. We evaluate how much large language models can accelerate and automate N-day exploit development.

(opens in new tab)
Article
Jun 3, 2026

Mapping AI-enabled cyber threats: Insights from the LLM ATT&CK Navigator

A new analysis maps a year of real-world AI-enabled cyberattacks onto the MITRE ATT&CK framework to show how threat actors are weaponizing AI.

(opens in new tab)
Article
Jun 2, 2026

Expanding Project Glasswing

We’re extending Project Glasswing to approximately 150 new organizations in more than fifteen countries.

(opens in new tab)
Article
May 22, 2026

Project Glasswing: An initial update

An early update on what we've learned from Project Glasswing.

(opens in new tab)
Article
May 22, 2026

Measuring LLMs’ ability to develop exploits

Two new academic benchmarks measure AI models' ability to develop exploits, plus an updated benchmark for smart contract exploitation.

(opens in new tab)
Article
May 22, 2026

Anthropic's coordinated vulnerability disclosure dashboard

A running count of the vulnerabilities Anthropic has found with Claude and reported to open-source maintainers, with identifier records and a disclosure ledger.

(opens in new tab)
Article
Apr 7, 2026

Assessing Claude Mythos Preview’s cybersecurity capabilities

Technical details on how we tested Claude Mythos Preview, a model strikingly capable at computer security tasks, and what we found.

(opens in new tab)
Article
Mar 6, 2026

Reverse engineering Claude's CVE-2026-2796 exploit

This post dives deep into how Claude wrote an exploit for one of the vulnerabilities it found in Firefox.

(opens in new tab)
Article
Feb 5, 2026

LLM-discovered 0-days

AI models can now find high-severity vulnerabilities at scale. We're using Claude to find and help fix vulnerabilities in open source software.

(opens in new tab)
Article
Jan 16, 2026

AI models on realistic cyber ranges

Current Claude models can succeed at multistage attacks on networks with dozens of hosts using only standard, open-source tools.

(opens in new tab)
Article
Jan 14, 2026

Finding Bugs with Claude and Property-based Testing

We developed a Claude-powered agent that efficiently identifies bugs in large software projects across the Python ecosystem.

(opens in new tab)
Article
Jan 8, 2026

Experimenting with AI to Defend Critical Infrastructure

Anthropic partnered with Pacific Northwest National Laboratory to explore how AI can help defenders find and fix vulnerabilities before attackers do.

(opens in new tab)

The enterprise guide to securing coding agents

How security and technical leaders can understand and bound risk as they scale Claude Code

Read more
Webinar
On demand

The State of Cybersecurity: What Frontier AI Changes for Security Leaders

A briefing for CISOs and security leaders on what attackers can do with AI now, and how to adjust your security program.

Article
Sep 1, 2026

Developing Enterprise Frontier Safeguards with our customers

Enterprise Frontier Safeguards (EFS) combines the privacy of zero data retention with state-of-the-art safeguards for detecting misuse.

(opens in new tab)
Article
Oct 7, 2026

Getting started with Claude Security

Set up Claude Security, create your first Project, review findings, and find tips for ongoing use.

(opens in new tab)
Article
Jul 17, 2026

Zero risk isn't the job: a CISO's guide to agentic AI

Anthropic's Deputy CISO, Jason Clinton, shares his team's lessons learned adopting agentic AI, and the risk assessment framework they've developed for building and deploying agents securely.

Article
May 27, 2026

Using LLMs to secure source code

We share best practices for how you can work with Claude Opus to build a threat model, discover vulnerabilities in your codebase, then verify, triage, and patch them.

Article
May 27, 2026

Zero Trust for AI agents

We share a security framework for deploying autonomous AI agents in the enterprise, covering the new threat landscape, a tiered Zero Trust architecture, and defensive operations built for AI-accelerated attacks.

Claude Security
Webinar
On demand

Secure the Advantage: A CISO’s Guide to Agentic AI

CISOs are being asked to approve agentic AI use cases that didn't exist six months ago, often without a governance playbook, a…

Claude Cowork
(opens in new tab)
Article
Apr 22, 2026

Vulnerability Detection Agent

Build a vulnerability-discovery agent with the Claude Agent SDK that threat-models a C target, hunts memory-safety bugs with built-in file tools, and triages findings into a structured report.

(opens in new tab)
Article
Apr 10, 2026

Preparing your security program for AI-accelerated offense

AI is changing the speed at which vulnerabilities are found and exploited. We're publishing an initial set of recommendations to shore up your defenses based on our own findings and security practices.

Claude Enterprise
Article
Apr 7, 2026

Threat Intelligence Enrichment Agent

Build an agent that autonomously investigates IOCs by querying multiple threat intel sources, cross-referencing findings, mapping to MITRE ATT&CK, and producing structured reports for SIEM and SOAR integration.

(opens in new tab)

Introducing the Anthropic Cyber Mission

A long-term commitment to securing the systems everyone depends on, supporting defenders with tools, research, and resources.

Read more (opens in new tab)
Article
Oct 6, 2026

Expanding the Cyber Verification Program

We’re launching a new, expanded version of our Cyber Verification Program (CVP), which makes advanced cyber capabilities and reduced blocking classifiers available to qualifying security professionals.

(opens in new tab)
Article
Oct 6, 2026

How Comcast and Booz Allen use Claude Mythos to find exploit chains and secure their codebases

Security teams at Comcast and Booz Allen used Claude Mythos-class models through Project Glasswing to find, validate, and fix vulnerabilities their existing scanners missed.

Article
Aug 21, 2026

Bringing the cybersecurity capabilities of Claude Mythos 5 to more defenders

Article
Jul 6, 2026

Government of Alberta uses Claude to find and fix cybersecurity vulnerabilities across government systems

The Government of Alberta has been using Claude Code with both Opus and Sonnet models to review its systems, find vulnerabilities, and fix them.

(opens in new tab)
Webinar
On demand

Claude Security: Putting Claude to Work for Defenders

The metric that matters for security teams today is time from scan to shipped fix. Claude Security is built around closing that…

Claude Security Claude Code
(opens in new tab)
Article
May 21, 2026

How our partners are putting Opus to work for cybersecurity

Learn how companies like Wiz, Palo Alto Networks, and Accenture are using Claude Opus to find and fix vulnerabilities faster and deploy AI defense at scale.

Claude Security Claude Platform
Article
May 12, 2026

How Anthropic's cybersecurity team built a threat detection platform with Claude Code

Jackie Bow, technical lead for Anthropic's Detection Platform Engineering team, shares how her team uses Claude Code to build tools that automate alert triage, accelerate investigations, and transform how security analysts work.

Claude Code
Webinar
On demand

Long Running Agents: How Outtake built a cyber investigator on Claude

AI is making it cheaper and faster for bad actors to operate online. In response, Outtake built a fleet of cyber agents to fight…

Claude Platform
(opens in new tab)
Article
Mar 6, 2026

Partnering with Mozilla to improve Firefox's security

Claude Opus 4.6 found 22 Firefox vulnerabilities in two weeks, 14 rated high-severity, with proofs-of-concept and candidate patches for Mozilla.

(opens in new tab)