The AI-native SDLC playbook

How to transform your software development lifecycle with AI—stage by stage. ‍

Read more
Article
May 27, 2026

Zero Trust for AI agents

We share a security framework for deploying autonomous AI agents in the enterprise, covering the new threat landscape, a tiered Zero Trust architecture, and defensive operations built for AI-accelerated attacks.

Claude Security
Article
Nov 23, 2026

The enterprise guide to securing coding agents

How security and technical leaders can understand and bound risk as they scale Claude Code

Claude Code
Article
May 14, 2026

How Claude Code works in large codebases: Best practices and where to start

The most successful Claude Code deployments share a set of recognizable patterns across configurations, tooling, and org structure. This article is part of Claude Code at scale, a new series covering best practices for engineering organizations building with Claude Code at enterprise scale.

Claude Code
Article
Sep 29, 2026

Agents you can coach: how Asana builds human-agent teams with Claude

Arnab Bose, Chief Product Officer at Asana, on how Asana runs AI agents as teammates with scoped roles, shared memory, and work that everyone can see. ‍

Claude Platform
Article
Aug 20, 2026

How monday.com transformed its platform into an agent-first product where humans and agents collaborate

After it hit a ceiling with add-on AI features, monday rebuilt its platform around Claude. Two months and five million agent interactions later, its team shares five lessons from the transition to an agent-first product.

Claude Enterprise
Article
Jul 16, 2026

How Anthropic runs large-scale code migrations with Claude Code

A step-by-step guide to running large code migrations with AI agents — including Bun's million-line Zig-to-Rust port.

Claude Code