Deploying Claude across financial services
In this guide, we share how financial services firms are using Claude to compress their most time-consuming work, including customer examples and a practical adoption roadmap.
Read moreMorgan Stanley works with Claude to investigate financial differences and help fund administration
Morgan Stanley worked with Anthropic to create agents that trace information and investigate exceptions, giving finance and fund specialists more time for work that requires their judgment.
Claude for Financial Advisors
Financial advisors can now connect Claude to the custodians, portfolio platforms, CRMs, and planning tools they depend on, along with new skills tailored to the daily work of a financial advisor.
How Anthropic's finance team uses Claude to shape the narrative behind the numbers
Alice Fong, on the corporate finance and strategy team at Anthropic, shares how she uses Claude to maintain a single coherent financial narrative for the CFO and board, and free up 10 to 20 hours a week for higher-impact work.
T. Rowe Price brings more of Claude to its investment process
T. Rowe Price's portfolio managers and analysts are working with Claude and Claude Cowork on fundamental research, and its developers are building investment tools with Claude Code.
Claude for Financial Services: Putting agents to work
A practitioner’s session on Claude capabilities specifically for financial services. We’ll show Claude taking on the analyst-…