Building an AI-native revenue organization
In this guide, we share how revenue leaders can roll out Claude across a sales organization, including the setup decisions, a three-phase rollout plan, and an ROI measurement framework.
Read moreBringing Salesforce into Claude
Sellers can now research companies, prep for calls, review pipeline, and draft CRM updates with our new Salesforce in Claude plugin.
How an Anthropic sales leader uses Claude Cowork to run a 4,000-account book
Travis Bryant, Head of US Mid-Market GTM at Anthropic, shares how he uses Claude Cowork to prepare customer briefs and weekly forecasts, and to run an overnight territory scoring that used to take cross-functional teams hundreds of hours. Travis walks through how he uses Claude Cowork to prepare customer briefs, pull weekly forecasts, and score 4,000 accounts overnight.
How Anthropic's business development team uses Claude to run inbound and outbound at scale
John Albert, a business development rep at Anthropic, shares how his team uses Claude to research account books, draft customer replies, and address the ad-hoc requests that used to queue behind data teams.
How Anthropic’s sales team run their week with Cowork
Two members of Anthropic's sales team, Travis Bryant, Head of US Mid-Market GTM, and Brittney Tong, Growth Account Executive,…